# Changelog

## 0.3.0 (2026-05-11)

Full Changelog: [v0.2.0...v0.3.0](https://github.com/anthropics/anthropic-sdk-java/compare/v0.2.0...v0.3.0)

### Features

* **aws:** Add AWS client for Claude Platform on AWS ([a36794d](https://github.com/anthropics/anthropic-sdk-java/commit/a36794d17d1ac12ad0b469f5e75a436535a81556))
* **client:** improve logging ([4c161dd](https://github.com/anthropics/anthropic-sdk-java/commit/4c161dd1be3eb4bbd88fc1869055634ab89ae991))


### Bug Fixes

* **aws,bedrock:** don't require Content-Type for body-less SigV4 requests ([#1229](https://github.com/anthropics/anthropic-sdk-java/issues/1229)) ([8a4b784](https://github.com/anthropics/anthropic-sdk-java/commit/8a4b7846abb338f6409ceaac8a6f5e5f77901a67))

## 0.2.0 (2026-04-09)

Full Changelog: [v0.1.1...v0.2.0](https://github.com/anthropics/anthropic-sdk-java/compare/v0.1.1...v0.2.0)

### Features

* **api:** Add beta advisor tool ([17d360c](https://github.com/anthropics/anthropic-sdk-java/commit/17d360c1a8c39135a6b50a34c03f13ef2eeabb83))

## 0.1.1 (2026-04-01)

Full Changelog: [v0.1.0...v0.1.1](https://github.com/anthropics/anthropic-sdk-java/compare/v0.1.0...v0.1.1)

### Chores

* **internal:** client updates ([3300daa](https://github.com/anthropics/anthropic-sdk-java/commit/3300daab031d759976e15a7a2f5fe16be4b8c02f))
